# Caching
Source: https://modelcontextprotocol.io/specification/2026-07-28/server/utilities/caching

The Model Context Protocol (MCP) supports caching for some results. This allows clients to cache responses and reduce unnecessary re-fetching.
Caching is complementary to [change notifications](#interaction-with-notifications)—both
mechanisms can coexist.

## Cacheable Results

Servers MUST include caching hints on results with `resultType: "complete"` returned by
the following operations:

* `server/discover`
* `tools/list`
* `prompts/list`
* `resources/list`
* `resources/templates/list`
* `resources/read`

Interim results with `resultType: "input_required"` (see
[multi round-trip requests](/specification/2026-07-28/basic/patterns/mrtr)) are not cacheable
and carry no caching hints.

## Cache Key

A cached response is identified by the request method together with the request
parameters that affect the result (for example, the `uri` for `resources/read`, or the
`cursor` for paginated list requests). Clients **MUST NOT** serve a cached response for
a request whose method or parameters differ from the request that produced it.

Results produced by retrying a request through the
[multi round-trip requests](/specification/2026-07-28/basic/patterns/mrtr) mechanism—that
is, requests carrying `inputResponses` or `requestState`—**MUST NOT** be cached,
as they depend on inputs that are not part of the cache key.

## Cacheable Model

Cacheable Results in MCP use two fields to provide caching hints to clients:

* The **Time-to-live (TTL) Field**, `ttlMs`, is an integer value in milliseconds specifying how long the client MAY consider the result fresh.
* The **Cache Scope Field**, `cacheScope`, indicates the intended scope of the cached response, either `"public"` or `"private"`.

### Time-to-Live (TTL) Field

The `ttlMs` field is a hint from the server indicating how long, in
milliseconds, the client MAY consider the result fresh. Semantics are
analogous to HTTP `Cache-Control: max-age`.

* If `ttlMs` is `0`, the response **SHOULD** be considered immediately stale. The client
  MAY re-fetch every time the result is needed.
* If `ttlMs` is positive, the client **SHOULD** consider the result fresh for that many
  milliseconds after receiving the response.
* If `ttlMs` is absent, clients **SHOULD** assume a default of `0` (immediately stale)
  and rely on their own caching heuristics or notifications. This should only occur in older server versions.
* If `ttlMs` is negative, clients **SHOULD** ignore it and treat it as `0`.

Servers **MUST** provide a `ttlMs` value that is `>= 0`.

> [!NOTE]
>
> TTL is a **freshness hint**, not a guarantee. Servers MAY change the
> underlying data before the TTL expires. The TTL tells the client how long it
> can reasonably avoid re-fetching, not how long the data is guaranteed to
> remain unchanged.

#### Freshness Calculation

A client records the local time at which the response was received (`t_received`). The
response is considered **fresh** while:

```
now < t_received + ttlMs
```

Once the TTL expires, the response is **stale** and the client **SHOULD** re-fetch on
next access.

Clients **SHOULD NOT** treat TTL as a polling interval that triggers automatic background
refetches. The TTL is a freshness hint: the client checks freshness when it needs the
data, and re-fetches only if stale. Implementations that do choose to poll **MUST**
apply jitter and backoff.

Clients **MAY** re-fetch before the TTL expires if they have reason to believe the data
has changed (e.g., receiving an unexpected error on a tool call indicating the method was
not found or the parameters were invalid).

Clients **MAY** serve stale responses if errors occur during re-fetching (e.g., network
issues, server downtime).

### Cache Scope Field

The `cacheScope` field controls who may cache a response, analogous to HTTP
`Cache-Control: public` vs `Cache-Control: private`.

| Value | Meaning |
| - | - |
| `"public"` | The response does not contain user-specific data. Any client, shared gateway, or caching proxy **MAY** store and serve the cached response to any user. |
| `"private"` | The response contains private data that is not meant to be shared between callers. Cached responses **MAY** be reused for the same authorization context. Caches **MUST NOT** be shared across authorization contexts (e.g. a different access token requires a different cache). |

#### Choosing a Cache Scope

* **`"public"`** is appropriate for lists of tools, prompts, and resource templates when
  they are identical for all users.
* **`"private"`** is appropriate for `resources/read` results that depend on the
  authenticated user, or for filtered list results that vary per user.

## Interaction with Notifications

TTL and server-push notifications are complementary:

* A server **MAY** provide `ttlMs` without advertising `listChanged: true` in its
  capabilities. In this case, the client relies entirely on TTL-based freshness.
* A server **MAY** advertise `listChanged: true` **and** provide `ttlMs`. In this case,
  the client can use the TTL to avoid unnecessary refetches between notifications, and
  the notification acts as an immediate invalidation signal.

When a relevant notification is received while a cached response is still fresh, the
notification **invalidates** the cached response and it should be considered immediately stale.
For a cached `resources/read` result, the relevant notification is
[`notifications/resources/updated`](/specification/2026-07-28/server/resources#subscriptions) for that
resource or a sub-resource of it.

```mermaid theme={null}
sequenceDiagram
    participant Client
    participant Server

    Client->>Server: tools/list
    Server-->>Client: { tools: [...], ttlMs: 300000 }
    Note over Client: Cache response, fresh for 5 min

    Note over Client: 2 minutes later...
    Client->>Client: Need tools list → cache still fresh, use cached

    Note over Client: 3 minutes later (TTL expired)...
    Client->>Client: Need tools list → cache stale
    Client->>Server: tools/list
    Server-->>Client: { tools: [...], ttlMs: 300000 }

    Note over Server: Tools change before TTL expires
    Server-->>Client: notifications/tools/list_changed
    Note over Client: Invalidate cache immediately
    Client->>Server: tools/list
    Server-->>Client: { tools: [...], ttlMs: 300000 }
```

## Interaction with Pagination

When a list result is [paginated](/specification/2026-07-28/server/utilities/pagination), each
page is an independently cacheable response—consistent with how HTTP
`Cache-Control` treats paginated resources.

* Each page response carries its own `ttlMs` value. The freshness clock for each page
  starts at the time that page was received.
* Servers **MAY** return different `ttlMs` values on different pages (e.g., a longer TTL
  for early pages of a stable list, a shorter TTL for the final page).
* When a cached page expires, the client **SHOULD** re-fetch that page using its cursor.
* There is no cross-page consistency guarantee. If the underlying data changes between
  page fetches, clients may observe duplicates or gaps.
* Clients that require a consistent snapshot of the full list **SHOULD** re-fetch from
  the beginning (without a cursor).
* If a cursor becomes invalid (e.g., the server returns an error for a previously valid
  cursor), the client **SHOULD** discard all cached pages and re-fetch from the
  beginning.

Servers **MUST** apply the same `cacheScope` to all response pages for a given list
request. For example, if the first page of a `tools/list` response has
`cacheScope: "private"`, all subsequent pages for that request **MUST** also be
`"private"`.

## Security Considerations

A `cacheScope` of `"public"` indicates that the response does not contain user-specific data and can be safely shared. Servers MUST be aware that responses with a `"public"` `cacheScope` may be shared between callers even if the Result is coming from an authenticated endpoint. For example, the Result from an authenticated `tools/list` call with a `"public"` `cacheScope` may be cached by a client and may be shared outside of the initial request's authorization context (i.e. different access tokens can leverage the same cache).

Server implementors:

* should ensure that the `cacheScope` correctly reflects the intended visibility of the primitive.
* MUST apply appropriate per-primitive access controls, and MUST NOT rely on
  `cacheScope` alone to prevent unauthorized access to primitives.