# Completion
Source: https://modelcontextprotocol.io/specification/2026-07-28/server/utilities/completion

The Model Context Protocol (MCP) provides a standardized way for servers to offer
autocompletion suggestions for the arguments of prompts and resource templates. When
users are filling in argument values for a specific prompt (identified by name) or
resource template (identified by URI), servers can provide contextual suggestions.

> [!NOTE]
>
> For brevity, the request examples on this page omit the `_meta` request
> metadata (`io.modelcontextprotocol/protocolVersion`,
> `io.modelcontextprotocol/clientInfo`, and
> `io.modelcontextprotocol/clientCapabilities`). Every request **MUST** include
> the required `_meta` fields; see
> [`_meta`](/specification/2026-07-28/basic/index#_meta).

## User Interaction Model

Completion in MCP is designed to support interactive user experiences similar to IDE code
completion.

For example, applications may show completion suggestions in a dropdown or popup menu as
users type, with the ability to filter and select from available options.

However, implementations are free to expose completion through any interface pattern that
suits their needs—the protocol itself does not mandate any specific user
interaction model.

## Capabilities

Servers that support completions **MUST** declare the `completions` capability:

```json theme={null}
{
  "capabilities": {
    "completions": {}
  }
}
```

## Protocol Messages

### Requesting Completions

To get completion suggestions, clients send a `completion/complete` request specifying
what is being completed through a reference type:

**Request:**

```json theme={null}
{
  "jsonrpc": "2.0",
  "id": 1,
  "method": "completion/complete",
  "params": {
    "ref": {
      "type": "ref/prompt",
      "name": "code_review"
    },
    "argument": {
      "name": "language",
      "value": "py"
    }
  }
}
```

**Response:**

```json theme={null}
{
  "jsonrpc": "2.0",
  "id": 1,
  "result": {
    "resultType": "complete",
    "completion": {
      "values": ["python", "pytorch", "pyside"],
      "total": 10,
      "hasMore": true
    }
  }
}
```

For prompts or URI templates with multiple arguments, clients should include previous completions in the `context.arguments` object to provide context for subsequent requests.

**Request:**

```json theme={null}
{
  "jsonrpc": "2.0",
  "id": 1,
  "method": "completion/complete",
  "params": {
    "ref": {
      "type": "ref/prompt",
      "name": "code_review"
    },
    "argument": {
      "name": "framework",
      "value": "fla"
    },
    "context": {
      "arguments": {
        "language": "python"
      }
    }
  }
}
```

**Response:**

```json theme={null}
{
  "jsonrpc": "2.0",
  "id": 1,
  "result": {
    "resultType": "complete",
    "completion": {
      "values": ["flask"],
      "total": 1,
      "hasMore": false
    }
  }
}
```

### Reference Types

The protocol supports two types of completion references:

| Type | Description | Example |
| - | - | - |
| `ref/prompt` | References a prompt by name | `{"type": "ref/prompt", "name": "code_review"}` |
| `ref/resource` | References a resource URI or URI template | `{"type": "ref/resource", "uri": "file:///{path}"}` |

### Completion Results

Servers return an array of completion values ranked by relevance, with:

* Maximum 100 items per response
* Optional total number of available matches
* Boolean indicating if additional results exist

## Message Flow

```mermaid theme={null}
sequenceDiagram
    participant Client
    participant Server

    Note over Client: User types argument
    Client->>Server: completion/complete
    Server-->>Client: Completion suggestions

    Note over Client: User continues typing
    Client->>Server: completion/complete
    Server-->>Client: Refined suggestions
```

## Data Types

### CompleteRequest

* `ref`: A `PromptReference` or `ResourceTemplateReference`. For
  `ResourceTemplateReference`, `uri` is a URI or URI template.
* `argument`: Object containing:
  * `name`: Argument name
  * `value`: Current value
* `context`: Optional object containing:
  * `arguments`: Optional mapping of already-resolved argument names to their values.

### CompleteResult

* `completion`: Object containing:
  * `values`: Array of suggestions (max 100)
  * `total`: Optional total matches
  * `hasMore`: Optional additional results flag

## Error Handling

Servers **SHOULD** return standard JSON-RPC errors for common failure cases:

* Method not found: `-32601` (Capability not supported)
* Invalid prompt name: `-32602` (Invalid params)
* Missing required arguments: `-32602` (Invalid params)
* Internal errors: `-32603` (Internal error)

## Implementation Considerations

1. Servers **SHOULD**:
   * Return suggestions sorted by relevance
   * Implement fuzzy matching where appropriate
   * Rate limit completion requests
   * Validate all inputs

2. Clients **SHOULD**:
   * Debounce rapid completion requests
   * Cache completion results where appropriate
   * Handle missing or partial results gracefully

## Security

Implementations **MUST**:

* Validate all completion inputs
* Implement appropriate rate limiting
* Control access to sensitive suggestions
* Prevent completion-based information disclosure