# Logging
Source: https://modelcontextprotocol.io/specification/2026-07-28/server/utilities/logging

> [!WARNING]
>
> **Deprecated**: The Logging feature is deprecated as of protocol version
> `2026-07-28`
> ([SEP-2577](https://github.com/modelcontextprotocol/modelcontextprotocol/pull/2577)).
> Under the [feature lifecycle policy](/community/feature-lifecycle), it remains
> in the specification for at least twelve months after this revision's release
> before it becomes eligible for removal. New implementations **SHOULD NOT**
> adopt it; existing implementations **SHOULD** migrate to logging to `stderr`
> for stdio transports, or to [OpenTelemetry](https://opentelemetry.io/) for
> structured observability. See the [deprecated features
> registry](/specification/2026-07-28/deprecated).

The Model Context Protocol (MCP) provides a standardized way for servers to send
structured log messages to clients. Clients control logging verbosity per-request via
`_meta`, with servers sending notifications containing severity levels, optional logger
names, and arbitrary JSON-serializable data.

## User Interaction Model

Implementations are free to expose logging through any interface pattern that suits their
needs—the protocol itself does not mandate any specific user interaction model.

## Capabilities

Servers that emit log message notifications **MUST** declare the `logging` capability:

```json theme={null}
{
  "capabilities": {
    "logging": {}
  }
}
```

## Log Levels

The protocol follows the standard syslog severity levels specified in
[RFC 5424](https://datatracker.ietf.org/doc/html/rfc5424#section-6.2.1):

| Level | Description | Example Use Case |
| - | - | - |
| debug | Detailed debugging information | Function entry/exit points |
| info | General informational messages | Operation progress updates |
| notice | Normal but significant events | Configuration changes |
| warning | Warning conditions | Deprecated feature usage |
| error | Error conditions | Operation failures |
| critical | Critical conditions | System component failures |
| alert | Action must be taken immediately | Data corruption detected |
| emergency | System is unusable | Complete system failure |

## Requesting Log Messages

### Per-request log level

To receive log messages for a specific request, include
`io.modelcontextprotocol/logLevel` in the request's `_meta`. The server **MUST NOT**
emit `notifications/message` for a request that does not include this field.

When the field is present, the server **MAY** send `notifications/message`
notifications at or above the requested level on the response stream of that
request, before the final response. `notifications/message` is request-scoped:
the server **MUST NOT** deliver it on a
[`subscriptions/listen`](/specification/2026-07-28/basic/patterns/subscriptions)
stream or on any stream other than the one carrying the response to the request
that set the log level.

## Protocol Messages

### Log Message Notifications

Servers send log messages using `notifications/message` notifications:

```json theme={null}
{
  "jsonrpc": "2.0",
  "method": "notifications/message",
  "params": {
    "level": "error",
    "logger": "database",
    "data": {
      "error": "Connection failed",
      "details": {
        "host": "localhost",
        "port": 5432
      }
    }
  }
}
```

## Error Handling

If the `io.modelcontextprotocol/logLevel` value carried in a request's `_meta`
is not a recognized [log level](#log-levels), the server **SHOULD** reject that
request with a standard JSON-RPC error:

* Invalid log level: `-32602` (Invalid params)
* Internal errors: `-32603` (Internal error)

## Implementation Considerations

1. Servers **SHOULD**:
   * Rate limit log messages
   * Include relevant context in data field
   * Use consistent logger names
   * Remove sensitive information

2. Clients **MAY**:
   * Present log messages in the UI
   * Implement log filtering/search
   * Display severity visually
   * Persist log messages

## Security

1. Log messages **MUST NOT** contain:
   * Credentials or secrets
   * Personal identifying information
   * Internal system details that could aid attacks

2. Implementations **SHOULD**:
   * Rate limit messages
   * Validate all data fields
   * Control log access
   * Monitor for sensitive content