# Pagination
Source: https://modelcontextprotocol.io/specification/2026-07-28/server/utilities/pagination

The Model Context Protocol (MCP) supports paginating list operations that may return
large result sets. Pagination allows servers to yield results in smaller chunks rather
than all at once.

Pagination is especially important when connecting to external services over the
internet, but also useful for local integrations to avoid performance issues with large
data sets.

> [!NOTE]
>
> For brevity, the request examples on this page omit the `_meta` request
> metadata (`io.modelcontextprotocol/protocolVersion`,
> `io.modelcontextprotocol/clientInfo`, and
> `io.modelcontextprotocol/clientCapabilities`). Every request **MUST** include
> the required `_meta` fields; see
> [`_meta`](/specification/2026-07-28/basic/index#_meta).

## Pagination Model

Pagination in MCP uses an opaque cursor-based approach, instead of numbered pages.

* The **cursor** is an opaque string token, representing a position in the result set
* **Page size** is determined by the server, and clients **MUST NOT** assume a fixed page
  size

## Response Format

Pagination starts when the server sends a **response** that includes:

* The current page of results
* An optional `nextCursor` field if more results exist

```json theme={null}
{
  "jsonrpc": "2.0",
  "id": "123",
  "result": {
    "resultType": "complete",
    "resources": [...],
    "nextCursor": "eyJwYWdlIjogM30=",
    "ttlMs": 300000,
    "cacheScope": "public"
  }
}
```

## Request Format

After receiving a cursor, the client can *continue* paginating by issuing a request
including that cursor:

```json theme={null}
{
  "jsonrpc": "2.0",
  "id": "124",
  "method": "resources/list",
  "params": {
    "cursor": "eyJwYWdlIjogM30="
  }
}
```

## Pagination Flow

```mermaid theme={null}
sequenceDiagram
    participant Client
    participant Server

    Client->>Server: List Request (no cursor)
    loop Pagination Loop
      Server-->>Client: Page of results + nextCursor
      Client->>Server: List Request (with cursor)
    end
```

## Operations Supporting Pagination

The following MCP operations support pagination:

* `resources/list` - List available resources
* `resources/templates/list` - List resource templates
* `prompts/list` - List available prompts
* `tools/list` - List available tools

## Implementation Guidelines

1. Servers **SHOULD**:
   * Provide stable cursors
   * Handle invalid cursors gracefully

2. Clients **SHOULD**:
   * Treat a missing `nextCursor` as the end of results
   * Support both paginated and non-paginated flows

3. Clients **MUST** treat cursors as opaque tokens:
   * Don't make assumptions about cursor format
   * Don't attempt to parse or modify cursors
   * Don't make any determination based on cursor value other than whether a
     non-null value was provided (e.g. an empty string is a valid cursor and
     thus **MUST NOT** be treated as the end of results)

## Error Handling

Invalid cursors **SHOULD** result in an error with code -32602 (Invalid params).